---
title: Models overview
url: https://platform.claude.com/docs/en/models/overview
description: Claude is a family of state-of-the-art large language models developed by Anthropic. This guide introduces the available models and compares their performance.
---

# Models overview

Claude is a family of state-of-the-art large language models developed by Anthropic. Compare the current lineup, find the model ID for every platform, and open each model's page for its full specs and resources.

<HomeQuickChip icon="Signpost" href="https://platform.claude.com/docs/en/about-claude/models/choosing-a-model">
  Choosing a model
</HomeQuickChip>

<HomeQuickChip icon="DollarSign" href="https://platform.claude.com/docs/en/about-claude/pricing">
  Pricing
</HomeQuickChip>

<HomeQuickChip icon="ArrowUpCircle" href="https://platform.claude.com/docs/en/about-claude/models/migration-guide">
  Migration guide
</HomeQuickChip>

## Latest models

If you’re unsure which model to use, start with [Claude Opus 5.6](https://platform.claude.com/docs/en/models/opus-5-6/overview) for most workloads. Use [Claude Fable 5.2](https://platform.claude.com/docs/en/models/fable-5-2/overview) for demanding reasoning and long-horizon agentic work, or when your evals on Claude Opus 5.6 at higher effort still fall short. All current models support text and image input, text output, multilingual capabilities, and tool use. If your organization uses zero data retention, check the [data retention requirements](https://platform.claude.com/docs/en/manage-claude/api-and-data-retention#model-specific-data-retention-requirements) before you choose Claude Opus 5.6 or Claude Fable 5.2.

| Feature | Claude Fable 5.2 | Claude Opus 5.6 | Claude Sonnet 5.6 | Claude Haiku 5.5 |
| :---- | :---- | :---- | :---- | :---- |
| Description | For demanding reasoning and long-horizon agentic work | For long-running agentic coding and knowledge work | The best combination of speed and intelligence | For high-volume, latency-sensitive tasks such as classification, extraction, and routing |
| Model page | [Claude Fable 5.2](https://platform.claude.com/docs/en/models/fable-5-2/overview) | [Claude Opus 5.6](https://platform.claude.com/docs/en/models/opus-5-6/overview) | [Claude Sonnet 5.6](https://platform.claude.com/docs/en/models/sonnet-5-6/overview) | [Claude Haiku 5.5](https://platform.claude.com/docs/en/models/haiku-5-5/overview) |
| Comparative latency | Moderate | Moderate | Fast | Fastest |
| [Pricing](https://platform.claude.com/docs/en/about-claude/pricing) | $8 / input MTok, $40 / output MTok | $4 / input MTok, $20 / output MTok | $2 / input MTok, $10 / output MTok | From $0.10 / input MTok, From $0.50 / output MTok |
| Claude API ID | `claude-fable-5-2` | `claude-opus-5-6` | `claude-sonnet-5-6` | `claude-haiku-5-5` |
| [Thinking](https://platform.claude.com/docs/en/build-with-claude/thinking) | Adaptive (always on) | Adaptive (always on) | Adaptive (always on) | Adaptive |
| [Default effort](https://platform.claude.com/docs/en/build-with-claude/effort) | `high` | `medium` | `medium` | `medium` |
| [Context window](https://platform.claude.com/docs/en/build-with-claude/context-windows) | 1M tokens | 1M tokens | 1M tokens | 1M tokens |
| Max output | 128K tokens | 128K tokens | 128K tokens | 128K tokens |
| Reliable knowledge cutoff | Jun 2026 | Oct 2026 | Oct 2026 | Jun 2026 |
| Training data cutoff | Jun 2026 | Oct 2026 | Oct 2026 | Jun 2026 |
| [Retirement](https://platform.claude.com/docs/en/about-claude/model-deprecations) | Not sooner than November 9, 2027 | Not sooner than December 21, 2027 | Not sooner than December 21, 2027 | Not sooner than October 7, 2027 |
| Claude API alias | `claude-fable-5-2` | `claude-opus-5-6` | `claude-sonnet-5-6` | `claude-haiku-5-5` |
| [Amazon Bedrock ID](https://platform.claude.com/docs/en/build-with-claude/claude-in-amazon-bedrock) | `global.anthropic.claude-fable-5-2` | `global.anthropic.claude-opus-5-6` | `global.anthropic.claude-sonnet-5-6` | `anthropic.claude-haiku-5-5` |
| [Claude Models on Google Cloud (Google managed) ID](https://platform.claude.com/docs/en/build-with-claude/claude-models-on-google-cloud/google-managed) | `claude-fable-5-2` | `claude-opus-5-6` | `claude-sonnet-5-6` | `claude-haiku-5-5` |
| [Microsoft Foundry ID](https://platform.claude.com/docs/en/build-with-claude/claude-in-microsoft-foundry) | `claude-fable-5-2` | `claude-opus-5-6` | `claude-sonnet-5-6` | `claude-haiku-5-5` |
| [Claude Platform on AWS ID](https://platform.claude.com/docs/en/build-with-claude/claude-platform-on-aws) | `claude-fable-5-2` | `claude-opus-5-6` | `claude-sonnet-5-6` | `claude-haiku-5-5` |
| [Claude Models on Google Cloud (Anthropic managed) ID](https://platform.claude.com/docs/en/build-with-claude/claude-models-on-google-cloud/anthropic-managed) | `claude-fable-5-2` | `claude-opus-5-6` | `claude-sonnet-5-6` | `claude-haiku-5-5` |

* **Comparative latency:** Relative to the current lineup. Actual latency depends on prompt length, output length, and thinking effort.
* **Pricing:** Base price per million tokens. Batch API requests are 50% off; prompt cache reads cost 10% of the base input price (2.5% on Claude Fable 5.2 and Claude Fable 5.1, 5% on Claude Opus 5.6, Claude Opus 5.5, Claude Sonnet 5.6, and Claude Sonnet 5.5). See Pricing for cache writes, long-context, and per-platform pricing.
* **Claude API ID:** Every Claude model ID is a pinned snapshot, including the dateless IDs used from the 4.6 generation on.
* **Thinking:** Adaptive thinking lets the model decide how much to think, steered by effort. Extended thinking is the manual thinking.type “enabled” + budget\_tokens mode on earlier models; it is deprecated on Claude Opus 4.6 and Claude Sonnet 4.6 and not accepted on later models.
* **Default effort:** The effort parameter’s default on the Claude API. Set effort explicitly to use a different level.
* **Context window:** 1M tokens is roughly 555k words or 2.5M Unicode characters on the current tokenizer (introduced with Claude Opus 4.7); models before it fit about 750k words in 1M tokens. 200k tokens is roughly 150k words.
* **Max output:** Synchronous Messages API limit. On the Message Batches API, Claude Opus 5.5, Claude Opus 5, Claude Sonnet 5.5, Claude Sonnet 5, Claude Haiku 5.5, Claude Opus 4.8, Claude Opus 4.7, Claude Opus 4.6, and Claude Sonnet 4.6 support up to 300k output tokens with the output-300k-2026-03-24 beta header.
* **Reliable knowledge cutoff:** The date through which the model’s knowledge is most extensive and reliable. Training data cutoff (under Additional details) is the broader range of data used. See Anthropic’s Transparency Hub for details.
* **Retirement:** Anthropic’s commitment for the platforms that Anthropic operates. Partner-operated platforms set their own dates.
* **Claude API alias:** For models before the 4.6 generation, the alias is a convenience pointer that resolves to the dated ID. Dateless IDs are their own pinned snapshot; the alias row repeats them.
* **Amazon Bedrock ID:** The ID on Bedrock’s bedrock-mantle endpoint; a model that Bedrock serves only on its bedrock-runtime endpoint shows its inference profile ID instead. Bedrock offers global endpoints (dynamic routing) and regional endpoints (guaranteed data routing) for Claude Sonnet 4.5 and later, and sets its own lifecycle dates.
* **Claude Models on Google Cloud (Google managed) ID:** Claude Models on Google Cloud (Google managed) offers global, multi-region, and regional endpoints, and sets its own lifecycle dates.
* **Microsoft Foundry ID:** Foundry deployments default to the Claude API model ID (the alias, where one exists); the deployment name is what you send. Foundry follows the Claude API lifecycle schedule.
* **Claude Platform on AWS ID:** Claude Platform on AWS uses the Claude API model IDs (the dateless form where the Claude API has an alias), not Bedrock-style IDs, and follows Anthropic’s first-party model lifecycle.

See [Model IDs and versioning](https://platform.claude.com/docs/en/about-claude/models/model-ids-and-versions) and [Pricing](https://platform.claude.com/docs/en/about-claude/pricing).

Once you’ve picked a model, [learn how to make your first API call](https://platform.claude.com/docs/en/get-started). To understand how model IDs, aliases, and snapshots work, see [Model IDs and versioning](https://platform.claude.com/docs/en/about-claude/models/model-ids-and-versions). For the reliable-knowledge and training-data cutoffs behind each model, see Anthropic’s [Transparency Hub](https://www.anthropic.com/transparency).

## All models

Older models might still be available, but where possible, you should default to the [latest models](https://platform.claude.com/docs/en/models/overview#latest-models-comparison). To move to a newer model, see [Migration guides](https://platform.claude.com/docs/en/about-claude/models/migration-guide). For retirement dates, see [Model deprecations](https://platform.claude.com/docs/en/about-claude/model-deprecations).

| Model | Capabilities: Context window | Capabilities: Max output | Base tokens: Input | Base tokens: Output |
| :---- | :---- | :---- | :---- | :---- |
| [Claude Fable 5.2](https://platform.claude.com/docs/en/models/fable-5-2/overview) | 1M tokens | 128K tokens | $8 / MTok | $40 / MTok |
| [Claude Opus 5.6](https://platform.claude.com/docs/en/models/opus-5-6/overview) | 1M tokens | 128K tokens | $4 / MTok | $20 / MTok |
| [Claude Sonnet 5.6](https://platform.claude.com/docs/en/models/sonnet-5-6/overview) | 1M tokens | 128K tokens | $2 / MTok | $10 / MTok |
| [Claude Haiku 5.5](https://platform.claude.com/docs/en/models/haiku-5-5/overview) | 1M tokens | 128K tokens | From $0.10 / MTok | From $0.50 / MTok |
| [Claude Mythos 5.2](https://platform.claude.com/docs/en/models/mythos-5-2/overview) ([limited availability](https://support.claude.com/articles/14604842)) | 1M tokens | 128K tokens | $8 / MTok | $40 / MTok |
| [Claude Fable 5.1](https://platform.claude.com/docs/en/models/fable-5-1/overview) | 1M tokens | 128K tokens | $10 / MTok | $50 / MTok |
| [Claude Mythos 5.1](https://platform.claude.com/docs/en/models/mythos-5-1/overview) ([limited availability](https://support.claude.com/articles/14604842)) | 1M tokens | 128K tokens | $10 / MTok | $50 / MTok |
| [Claude Fable 5](https://platform.claude.com/docs/en/models/fable-5/overview) | 1M tokens | 128K tokens | $10 / MTok | $50 / MTok |
| [Claude Mythos 5](https://platform.claude.com/docs/en/models/mythos-5/overview) ([limited availability](https://support.claude.com/articles/14604842)) | 1M tokens | 128K tokens | $10 / MTok | $50 / MTok |
| [Claude Opus 5.5](https://platform.claude.com/docs/en/models/opus-5-5/overview) | 1M tokens | 128K tokens | $4 / MTok | $20 / MTok |
| [Claude Opus 5](https://platform.claude.com/docs/en/models/opus-5/overview) | 1M tokens | 128K tokens | $5 / MTok | $25 / MTok |
| [Claude Opus 4.8](https://platform.claude.com/docs/en/models/opus-4-8/overview) | 1M tokens | 128K tokens | $5 / MTok | $25 / MTok |
| [Claude Opus 4.7](https://platform.claude.com/docs/en/models/opus-4-7/overview) | 1M tokens | 128K tokens | $5 / MTok | $25 / MTok |
| [Claude Opus 4.6](https://platform.claude.com/docs/en/models/opus-4-6/overview) | 1M tokens | 128K tokens | $5 / MTok | $25 / MTok |
| [Claude Opus 4.5](https://platform.claude.com/docs/en/models/opus-4-5/overview) | 200K tokens | 64K tokens | $5 / MTok | $25 / MTok |
| Claude Opus 4.1 ([retired, except on Claude Models on Google Cloud (Google managed) and Bedrock](https://platform.claude.com/docs/en/about-claude/model-deprecations)) | 200K tokens | 32K tokens | $15 / MTok | $75 / MTok |
| Claude Opus 4 ([retired, except on Claude Models on Google Cloud (Google managed)](https://platform.claude.com/docs/en/about-claude/model-deprecations)) | 200K tokens | 32K tokens | $15 / MTok | $75 / MTok |
| [Claude Sonnet 5.5](https://platform.claude.com/docs/en/models/sonnet-5-5/overview) | 1M tokens | 128K tokens | $2 / MTok | $10 / MTok |
| [Claude Sonnet 5](https://platform.claude.com/docs/en/models/sonnet-5/overview) | 1M tokens | 128K tokens | $2 / MTok | $10 / MTok |
| [Claude Sonnet 4.6](https://platform.claude.com/docs/en/models/sonnet-4-6/overview) | 1M tokens | 128K tokens | $3 / MTok | $15 / MTok |
| Claude Sonnet 4.5 ([retired, except on Amazon Bedrock (bedrock-runtime)](https://platform.claude.com/docs/en/about-claude/model-deprecations)) | 200K tokens | 64K tokens | $3 / MTok | $15 / MTok |
| Claude Sonnet 4 ([retired, except on Claude Models on Google Cloud (Google managed)](https://platform.claude.com/docs/en/about-claude/model-deprecations)) | 200K tokens | 64K tokens | $3 / MTok | $15 / MTok |
| [Claude Haiku 4.5](https://platform.claude.com/docs/en/models/haiku-4-5/overview) | 200K tokens | 64K tokens | $1 / MTok | $5 / MTok |

* **MTok:** Million tokens. $5 / MTok is $5 for every million tokens.
* **Limited access:** Available only to organizations verified through Anthropic’s verification programs, such as the [Cyber Verification Program](https://support.claude.com/articles/14604842). To request access, apply to the program that covers your use case.
* **Retired:** May still be available on other cloud platforms. See [Model deprecations](https://platform.claude.com/docs/en/about-claude/model-deprecations) for more.

## Using the Models API

You can query model capabilities and token limits programmatically with the [Models API](https://platform.claude.com/docs/en/api/models/list). The response includes [`max_input_tokens`](https://platform.claude.com/docs/en/api/models#model_info.max_input_tokens), [`max_tokens`](https://platform.claude.com/docs/en/api/models#model_info.max_tokens), and a [`capabilities`](https://platform.claude.com/docs/en/api/models#model_info.capabilities) object for every available model.

Each model in the response also has a [`line`](https://platform.claude.com/docs/en/api/models#model_info.line) field, which names the model line it belongs to. Claude Opus 4.5 and Claude Opus 4.6 both report `opus`. Use `line` to group models, for example, in a model picker. `line` is `null` when a model belongs to no line. Read `line` instead of inferring it from the model’s `id`. Anthropic might add more lines, so don’t treat the set of values as fixed.

Each model’s `capabilities` object includes [`thinking.types.disabled`](https://platform.claude.com/docs/en/api/models#thinking_types.disabled), which reports whether the model accepts `thinking: {type: "disabled"}`, the setting that [turns thinking off](https://platform.claude.com/docs/en/build-with-claude/thinking/turn-off). `supported` is `false` when the model rejects `"disabled"` with a 400 error, and `true` on a model that doesn’t support thinking. Even when `supported` is `true`, the API can still reject a `"disabled"` request for another reason. One such reason is an [effort](https://platform.claude.com/docs/en/build-with-claude/effort) level that the model doesn’t allow with thinking off.

Each model’s `capabilities` object also includes [`thinking.types.between_tools`](https://platform.claude.com/docs/en/api/models#thinking_types.between_tools), which reports whether the model accepts `thinking: {type: "between_tools"}`, the setting that [turns off up-front thinking](https://platform.claude.com/docs/en/build-with-claude/thinking/turn-off). `supported` is `false` when the model rejects `"between_tools"` with a 400 error. Even when `supported` is `true`, the API can still reject a `"between_tools"` request for another reason, such as an [effort](https://platform.claude.com/docs/en/build-with-claude/effort) level that the model doesn’t allow with `"between_tools"`. For Claude Sonnet 5.5, for example, the Models API reports `thinking.types.between_tools.supported` as `true` and `thinking.types.disabled.supported` as `false`.

Each model’s `capabilities` object also includes [`server_tools`](https://platform.claude.com/docs/en/api/models#model_capabilities.server_tools), which reports whether the model accepts the [web search](https://platform.claude.com/docs/en/agents-and-tools/tool-use/web-search-tool) and [code execution](https://platform.claude.com/docs/en/agents-and-tools/tool-use/code-execution-tool) tools. It doesn’t cover other server tools, such as web fetch. `server_tools.web_search.supported` and `server_tools.code_execution.supported` are `true` when the model accepts at least one version of that tool, not necessarily every version. `server_tools.supported` is `true` when the model accepts at least one of the two tools. Even when a tool is supported, your organization’s settings can still cause a request that uses it to fail. For example, an administrator can [disable web search](https://platform.claude.com/docs/en/agents-and-tools/tool-use/web-search-tool#how-to-use-web-search).

The top-level [`code_execution`](https://platform.claude.com/docs/en/api/models#model_capabilities.code_execution) capability is a different check. It reports whether code that Claude runs in the code execution tool can call the request’s other tools, as in [programmatic tool calling](https://platform.claude.com/docs/en/agents-and-tools/tool-use/programmatic-tool-calling). For Claude Haiku 4.5, for example, the Models API reports `server_tools.code_execution.supported` as `true` and `code_execution.supported` as `false`.

Each model’s `capabilities` object also includes `async_tools`, which reports whether the model supports [async tools](https://platform.claude.com/docs/en/agents-and-tools/tool-use/async-tools). With async tools, you answer a slow tool call right away and send its result later. When `async_tools.supported` is `false`, a request returns a 400 error if it has the `wait_20261101` tool or a `tool_result` block with `status: "running"`. Even when `supported` is `true`, the API can still reject such a request for another reason. Examples are a call that [can’t be async](https://platform.claude.com/docs/en/agents-and-tools/tool-use/make-tool-calls-async#which-calls-can-be-async) and an organization with HIPAA readiness enabled.

The API reference lists the List Models endpoint’s parameters and full response.

(See the `models/list` method in [the API reference](https://platform.claude.com/docs/en/api/models/list).)

## Prompt and output performance

Current Claude models excel at reasoning, coding, multilingual tasks, long-context handling, honesty, and image processing. For general and model-specific prompting guidance, see [Prompting best practices](https://platform.claude.com/docs/en/build-with-claude/prompt-engineering/claude-prompting-best-practices).

Claude’s engaging responses suit applications that need rich, human-like interactions. If you prefer shorter responses, use [prompt engineering](https://platform.claude.com/docs/en/build-with-claude/prompt-engineering) to guide the model toward the length you want.

## Get started with Claude

Whether you’re a developer looking to integrate Claude into your applications or a user wanting to experience the power of AI firsthand, the following resources can help.

<CardGroup cols={3}>
  <Card title="Start building with Claude" icon="check" href="https://platform.claude.com/docs/en/home">
    Choose a model, pick how you build, and install an SDK.
  </Card>

  <Card title="Quickstart" icon="lightning" href="https://platform.claude.com/docs/en/get-started">
    Learn how to make your first API call in minutes.
  </Card>

  <Card title="Choosing a model" icon="compass" href="https://platform.claude.com/docs/en/about-claude/models/choosing-a-model">
    Establish criteria and pick the right model for your use case.
  </Card>

  <Card title="Pricing" icon="coins" href="https://platform.claude.com/docs/en/about-claude/pricing">
    Complete pricing, including batch discounts and prompt caching rates.
  </Card>

  <Card title="Model deprecations" icon="clock" href="https://platform.claude.com/docs/en/about-claude/model-deprecations">
    Lifecycle status and retirement commitments for every model.
  </Card>

  <Card title="Claude Console" icon="code" href="https://platform.claude.com/">
    Craft and test prompts directly in your browser.
  </Card>
</CardGroup>

Looking to chat with Claude? Visit [claude.ai](https://claude.ai). If you have questions, contact the [support team](https://support.claude.com/) or the [Discord community](https://www.anthropic.com/discord).
